---
title: Classifying content with structured outputs
url: https://platform.claude.com/docs/en/build-with-claude/structured-outputs/classify-content
description: Classify feedback by category, tags, and sentiment in JSON that matches a schema.
featureMetadata:
  status: stable
  zdr:
    eligibility: qualified
    note: "Restrictions apply to [Covered Models](https://platform.claude.com/docs/en/manage-claude/api-and-data-retention#model-specific-data-retention-requirements). Your prompts and Claude's outputs are not stored. Only the JSON schema is cached, for up to 24 hours since last use. This also covers strict tool use (`strict: true` on tools), which uses the same grammar pipeline."
  supportedModels:
    - claude-fable-5-2
    - claude-mythos-5-2
    - claude-fable-5-1
    - claude-mythos-5-1
    - claude-fable-5
    - claude-mythos-5
    - claude-mythos-preview
    - claude-opus-5-6
    - claude-opus-5-5
    - claude-opus-5
    - claude-sonnet-5-6
    - claude-sonnet-5-5
    - claude-sonnet-5
    - claude-haiku-5-5
    - claude-haiku-4-5-20251001
    - claude-opus-4-8
    - claude-opus-4-7
    - claude-opus-4-6
    - claude-sonnet-4-6
    - claude-opus-4-5-20251101
  supportedPlatforms:
    Claude API: stable
    Amazon Bedrock: stable
    Amazon Bedrock (bedrock-runtime): stable
    Claude Platform on AWS: stable
    Claude Models on Google Cloud (Anthropic managed): stable
    Claude Models on Google Cloud (Google managed): stable
    Microsoft Foundry: stable
---

[Structured outputs](https://platform.claude.com/docs/en/build-with-claude/structured-outputs) make Claude’s response follow a JSON schema that you send with the request. Use them to sort content, such as feedback, into categories that your code can act on.

## Classify customer feedback

This request asks for the feedback’s category, confidence score, tags, and sentiment:

<CodeGroup>
  <CodeGroupItem>
    This request sends the access token from your [CLI sign-in](https://platform.claude.com/docs/en/manage-claude/authentication#sign-in-with-the-cli). A workload, such as a CI job, uses a token from [Workload Identity Federation](https://platform.claude.com/docs/en/manage-claude/workload-identity-federation#authenticate-from-your-workload) instead. If you have a Developer API key, [send the key in place of the token](https://platform.claude.com/docs/en/manage-claude/api-keys#run-the-docs-samples-with-a-key).

    ```bash cURL
    curl https://api.anthropic.com/v1/messages \
      -H "content-type: application/json" \
      -H "Authorization: Bearer $(ant auth print-credentials --access-token)" \
      -H "anthropic-version: 2026-10-21" \
      -d '{
        "model": "claude-opus-5-6",
        "max_tokens": 1024,
        "messages": [
          {
            "role": "user",
            "content": "Classify this feedback: Great product, fast shipping!"
          }
        ],
        "output_config": {
          "format": {
            "type": "json_schema",
            "schema": {
              "type": "object",
              "properties": {
                "category": {"type": "string"},
                "confidence": {"type": "number"},
                "tags": {"type": "array", "items": {"type": "string"}},
                "sentiment": {"type": "string"}
              },
              "required": ["category", "confidence", "tags", "sentiment"],
              "additionalProperties": false
            }
          }
        }
      }'
    ```
  </CodeGroupItem>

  ```bash CLI
  ant messages create <<'YAML'
  model: claude-opus-5-6
  max_tokens: 1024
  messages:
    - role: user
      content: "Classify this feedback: Great product, fast shipping!"
  output_config:
    format:
      type: json_schema
      schema:
        type: object
        properties:
          category:
            type: string
          confidence:
            type: number
          tags:
            type: array
            items:
              type: string
          sentiment:
            type: string
        required:
          - category
          - confidence
          - tags
          - sentiment
        additionalProperties: false
  YAML
  ```

  ```python Python
  from pydantic import BaseModel

  client = Anthropic()


  class Classification(BaseModel):
      category: str
      confidence: float
      tags: list[str]
      sentiment: str


  feedback_text = "Great product, but the delivery was slow."
  response = client.messages.parse(
      model="claude-opus-5-6",
      max_tokens=1024,
      output_format=Classification,
      messages=[{"role": "user", "content": f"Classify this feedback: {feedback_text}"}],
  )

  print(response.parsed_output)
  ```

  ```typescript TypeScript
  import { z } from "zod";
  import { zodOutputFormat } from "@anthropic-ai/sdk/helpers/zod";

  const client = new Anthropic();

  const ClassificationSchema = z.object({
    category: z.string(),
    confidence: z.number(),
    tags: z.array(z.string()),
    sentiment: z.string()
  });

  const feedbackText = "Great product, but the delivery was slow.";
  const response = await client.messages.parse({
    model: "claude-opus-5-6",
    max_tokens: 1024,
    output_config: { format: zodOutputFormat(ClassificationSchema) },
    messages: [{ role: "user", content: `Classify this feedback: ${feedbackText}` }]
  });

  console.log(response.parsed_output);
  ```

  ```csharp C#
  AnthropicClient client = new();

  string feedbackText = "Great product, fast shipping!";

  var parameters = new MessageCreateParams
  {
      Model = Model.ClaudeOpus5_6,
      MaxTokens = 1024,
      Messages = [new UserMessageParam { Content = $"Classify this feedback: {feedbackText}" }],
      OutputConfig = new OutputConfig
      {
          Format = new JsonOutputFormat
          {
              Schema = new Dictionary<string, JsonElement>
              {
                  ["type"] = JsonSerializer.SerializeToElement("object"),
                  ["properties"] = JsonSerializer.SerializeToElement(new
                  {
                      category = new { type = "string" },
                      confidence = new { type = "number" },
                      tags = new { type = "array", items = new { type = "string" } },
                      sentiment = new { type = "string" },
                  }),
                  ["required"] = JsonSerializer.SerializeToElement(new[] { "category", "confidence", "tags", "sentiment" }),
                  ["additionalProperties"] = JsonSerializer.SerializeToElement(false),
              },
          },
      },
  };

  var message = await client.Messages.Create(parameters);
  Console.WriteLine(message);
  ```

  ```go Go
  client := anthropic.NewClient()

  feedbackText := "Great product, fast shipping!"

  schema := map[string]any{
  	"type": "object",
  	"properties": map[string]any{
  		"category":   map[string]any{"type": "string"},
  		"confidence": map[string]any{"type": "number"},
  		"tags":       map[string]any{"type": "array", "items": map[string]any{"type": "string"}},
  		"sentiment":  map[string]any{"type": "string"},
  	},
  	"required":             []string{"category", "confidence", "tags", "sentiment"},
  	"additionalProperties": false,
  }

  response, err := client.Messages.New(context.TODO(), anthropic.MessageNewParams{
  	Model:     anthropic.ModelClaudeOpus5_6,
  	MaxTokens: 1024,
  	OutputConfig: anthropic.OutputConfigParam{
  		Format: anthropic.JSONOutputFormatParam{
  			Schema: schema,
  		},
  	},
  	Messages: []anthropic.MessageParam{
  		anthropic.NewUserMessage(anthropic.NewTextBlock(fmt.Sprintf("Classify this feedback: %s", feedbackText))),
  	},
  })
  if err != nil {
  	log.Fatal(err)
  }
  for _, block := range response.Content {
  	switch variant := block.AsAny().(type) {
  	case anthropic.TextBlock:
  		var result map[string]any
  		json.Unmarshal([]byte(variant.Text), &result)
  		fmt.Println(result)
  	}
  }
  ```

  ```java Java
  import com.fasterxml.jackson.annotation.JsonProperty;

  static class Classification {
      @JsonProperty("category")
      public String category;

      @JsonProperty("confidence")
      public double confidence;

      @JsonProperty("tags")
      public List<String> tags;

      @JsonProperty("sentiment")
      public String sentiment;
  }

  void main() {
      AnthropicClient client = AnthropicOkHttpClient.fromEnv();

      String feedbackText = "Great product, fast shipping!";

      StructuredMessageCreateParams<Classification> params = MessageCreateParams.builder()
          .model(Model.CLAUDE_OPUS_5_6)
          .maxTokens(1024L)
          .outputConfig(Classification.class)
          .addUserMessage("Classify this feedback: " + feedbackText)
          .build();

      StructuredMessage<Classification> response = client.messages().create(params);
      Classification result = response.content().stream()
          .flatMap(block -> block.text().stream())
          .findFirst().orElseThrow().text();
      IO.println(result.category + " (" + result.confidence + ")");
  }
  ```

  ```php PHP
  use Anthropic\Lib\Concerns\StructuredOutputModelTrait;
  use Anthropic\Lib\Contracts\StructuredOutputModel;

  $client = new Client();

  class Classification implements StructuredOutputModel
  {
      use StructuredOutputModelTrait;

      public string $category;
      public float $confidence;
      public array $tags;
      public string $sentiment;
  }

  $feedbackText = 'Great product, fast shipping!';

  $message = $client->messages->create(
      maxTokens: 1024,
      messages: [
          ['role' => 'user', 'content' => "Classify this feedback: {$feedbackText}"]
      ],
      model: 'claude-opus-5-6',
      outputConfig: ['format' => Classification::class],
  );

  $result = $message->parsedOutput();
  if ($result instanceof Classification) {
      echo "{$result->category} ({$result->confidence}): {$result->sentiment}\n";
  }
  ```

  ```ruby Ruby
  client = Anthropic::Client.new

  class Classification < Anthropic::BaseModel
    required :category, String
    required :confidence, Float
    required :tags, Anthropic::ArrayOf[String]
    required :sentiment, String
  end

  feedback_text = "Great product, fast shipping!"

  message = client.messages.create(
    model: Anthropic::Model::CLAUDE_OPUS_5_6,
    max_tokens: 1024,
    output_config: { format: Classification },
    messages: [
      { role: "user", content: "Classify this feedback: #{feedback_text}" }
    ]
  )
  puts message.parsed_output
  ```

  ```rust Rust
  // cargo add anthropic schemars serde --features anthropic/schemars,serde/derive
  #[derive(Debug, Deserialize, JsonSchema)]
  struct Classification {
      category: String,
      confidence: f64,
      tags: Vec<String>,
      sentiment: String,
  }

  #[tokio::main]
  async fn main() -> anthropic::Result<()> {
      let client = Client::from_env()?;

      let feedback_text = "Great product, but the delivery was slow.";
      let question = MessageParam::user(format!("Classify this feedback: {feedback_text}"));
      let params = MessageCreateParams::builder()
          .model(Model::ClaudeOpus5_6)
          .max_tokens(1024)
          .messages([question])
          .build();
      let response = client.messages().parse::<Classification>(params).await?;
      println!("{:#?}", response.parsed_output?);
      Ok(())
  }
  ```
</CodeGroup>

## Next steps

<CardGroup cols={2}>
  <Card title="Structured outputs schema rules" icon="check" href="https://platform.claude.com/docs/en/build-with-claude/structured-outputs/schema-rules">
    Supported JSON Schema features, property order, complexity limits, and schema compilation.
  </Card>

  <Card title="Troubleshooting structured outputs" icon="wrench" href="https://platform.claude.com/docs/en/build-with-claude/structured-outputs/troubleshooting">
    Fix cut-off JSON, schema errors, and unexpected values.
  </Card>
</CardGroup>