---
title: Extracting data with structured outputs
url: https://platform.claude.com/docs/en/build-with-claude/structured-outputs/extract-data
description: Extract invoice fields from unstructured text into JSON that matches a schema.
featureMetadata:
  status: stable
  zdr:
    eligibility: qualified
    note: "Restrictions apply to [Covered Models](https://platform.claude.com/docs/en/manage-claude/api-and-data-retention#model-specific-data-retention-requirements). Your prompts and Claude's outputs are not stored. Only the JSON schema is cached, for up to 24 hours since last use. This also covers strict tool use (`strict: true` on tools), which uses the same grammar pipeline."
  supportedModels:
    - claude-fable-5-2
    - claude-mythos-5-2
    - claude-fable-5-1
    - claude-mythos-5-1
    - claude-fable-5
    - claude-mythos-5
    - claude-mythos-preview
    - claude-opus-5-6
    - claude-opus-5-5
    - claude-opus-5
    - claude-sonnet-5-6
    - claude-sonnet-5-5
    - claude-sonnet-5
    - claude-haiku-5-5
    - claude-haiku-4-5-20251001
    - claude-opus-4-8
    - claude-opus-4-7
    - claude-opus-4-6
    - claude-sonnet-4-6
    - claude-opus-4-5-20251101
  supportedPlatforms:
    Claude API: stable
    Amazon Bedrock: stable
    Amazon Bedrock (bedrock-runtime): stable
    Claude Platform on AWS: stable
    Claude Models on Google Cloud (Anthropic managed): stable
    Claude Models on Google Cloud (Google managed): stable
    Microsoft Foundry: stable
---

[Structured outputs](https://platform.claude.com/docs/en/build-with-claude/structured-outputs) make Claude’s response follow a JSON schema that you send with the request. Use them to turn unstructured text, such as an invoice, into fields that your code can read.

## Extract invoice fields

This request extracts the invoice number, date, customer name, line items, and total from the text of an invoice:

<CodeGroup>
  <CodeGroupItem>
    This request sends the access token from your [CLI sign-in](https://platform.claude.com/docs/en/manage-claude/authentication#sign-in-with-the-cli). A workload, such as a CI job, uses a token from [Workload Identity Federation](https://platform.claude.com/docs/en/manage-claude/workload-identity-federation#authenticate-from-your-workload) instead. If you have a Developer API key, [send the key in place of the token](https://platform.claude.com/docs/en/manage-claude/api-keys#run-the-docs-samples-with-a-key).

    ```bash cURL
    curl https://api.anthropic.com/v1/messages \
      -H "content-type: application/json" \
      -H "Authorization: Bearer $(ant auth print-credentials --access-token)" \
      -H "anthropic-version: 2026-10-21" \
      -d '{
        "model": "claude-opus-5-6",
        "max_tokens": 4096,
        "messages": [
          {
            "role": "user",
            "content": "Extract invoice data from: Invoice #12345, Date: 2024-01-15, Customer: Acme Corp, 2 widgets at $150.00 each, 1 setup fee at $200.00, Total: $500.00"
          }
        ],
        "output_config": {
          "format": {
            "type": "json_schema",
            "schema": {
              "type": "object",
              "properties": {
                "invoice_number": {"type": "string"},
                "date": {"type": "string"},
                "total_amount": {"type": "number"},
                "line_items": {
                  "type": "array",
                  "items": {
                    "type": "object",
                    "properties": {
                      "description": {"type": "string"},
                      "quantity": {"type": "number"},
                      "unit_price": {"type": "number"}
                    },
                    "required": ["description", "quantity", "unit_price"],
                    "additionalProperties": false
                  }
                },
                "customer_name": {"type": "string"}
              },
              "required": ["invoice_number", "date", "total_amount", "line_items", "customer_name"],
              "additionalProperties": false
            }
          }
        }
      }'
    ```
  </CodeGroupItem>

  ```bash CLI
  ant messages create <<'YAML'
  model: claude-opus-5-6
  max_tokens: 4096
  messages:
    - role: user
      content: |
        Extract invoice data from:
        Invoice #12345
        Date: 2024-01-15
        Customer: Acme Corp
        2 widgets at $150.00 each
        1 setup fee at $200.00
        Total: $500.00
  output_config:
    format:
      type: json_schema
      schema:
        type: object
        properties:
          invoice_number: {type: string}
          date: {type: string}
          total_amount: {type: number}
          line_items:
            type: array
            items:
              type: object
              properties:
                description: {type: string}
                quantity: {type: number}
                unit_price: {type: number}
              required: [description, quantity, unit_price]
              additionalProperties: false
          customer_name: {type: string}
        required: [invoice_number, date, total_amount, line_items, customer_name]
        additionalProperties: false
  YAML
  ```

  ```python Python
  from pydantic import BaseModel


  class LineItem(BaseModel):
      description: str
      quantity: float
      unit_price: float


  class Invoice(BaseModel):
      invoice_number: str
      date: str
      total_amount: float
      line_items: list[LineItem]
      customer_name: str


  client = anthropic.Anthropic()
  invoice_text = """
  Invoice #12345
  Date: 2024-01-15
  Customer: Acme Corp
  2 widgets at $150.00 each
  1 setup fee at $200.00
  Total: $500.00
  """

  response = client.messages.parse(
      model="claude-opus-5-6",
      max_tokens=4096,
      output_format=Invoice,
      messages=[
          {"role": "user", "content": f"Extract invoice data from: {invoice_text}"}
      ],
  )

  print(response.parsed_output)
  ```

  ```typescript TypeScript
  import { z } from "zod";
  import { zodOutputFormat } from "@anthropic-ai/sdk/helpers/zod";

  const client = new Anthropic();

  const LineItemSchema = z.object({
    description: z.string(),
    quantity: z.number(),
    unit_price: z.number()
  });

  const InvoiceSchema = z.object({
    invoice_number: z.string(),
    date: z.string(),
    total_amount: z.number(),
    line_items: z.array(LineItemSchema),
    customer_name: z.string()
  });

  const invoiceText = `
  Invoice #12345
  Date: 2024-01-15
  Customer: Acme Corp
  2 widgets at $150.00 each
  1 setup fee at $200.00
  Total: $500.00
  `;

  const response = await client.messages.parse({
    model: "claude-opus-5-6",
    max_tokens: 4096,
    output_config: { format: zodOutputFormat(InvoiceSchema) },
    messages: [{ role: "user", content: `Extract invoice data from: ${invoiceText}` }]
  });
  console.log(response.parsed_output);
  ```

  ```csharp C#
  AnthropicClient client = new();

  string invoiceText = """
      Invoice #12345
      Date: 2024-01-15
      Customer: Acme Corp
      2 widgets at $150.00 each
      1 setup fee at $200.00
      Total: $500.00
      """;

  var parameters = new MessageCreateParams
  {
      Model = Model.ClaudeOpus5_6,
      MaxTokens = 4096,
      OutputConfig = new OutputConfig
      {
          Format = new JsonOutputFormat
          {
              Schema = new Dictionary<string, JsonElement>
              {
                  ["type"] = JsonSerializer.SerializeToElement("object"),
                  ["properties"] = JsonSerializer.SerializeToElement(new
                  {
                      invoice_number = new { type = "string" },
                      date = new { type = "string" },
                      total_amount = new { type = "number" },
                      line_items = new
                      {
                          type = "array",
                          items = new
                          {
                              type = "object",
                              properties = new
                              {
                                  description = new { type = "string" },
                                  quantity = new { type = "number" },
                                  unit_price = new { type = "number" },
                              },
                              required = new[] { "description", "quantity", "unit_price" },
                              additionalProperties = false,
                          },
                      },
                      customer_name = new { type = "string" },
                  }),
                  ["required"] = JsonSerializer.SerializeToElement(new[] { "invoice_number", "date", "total_amount", "line_items", "customer_name" }),
                  ["additionalProperties"] = JsonSerializer.SerializeToElement(false),
              },
          },
      },
      Messages = [new UserMessageParam { Content = $"Extract invoice data from: {invoiceText}" }]
  };

  var message = await client.Messages.Create(parameters);
  Console.WriteLine(message);
  ```

  ```go Go
  client := anthropic.NewClient()

  invoiceText := `
  Invoice #12345
  Date: 2024-01-15
  Customer: Acme Corp
  2 widgets at $150.00 each
  1 setup fee at $200.00
  Total: $500.00
  `

  schema := map[string]any{
  	"type":                 "object",
  	"additionalProperties": false,
  	"properties": map[string]any{
  		"invoice_number": map[string]any{"type": "string"},
  		"date":           map[string]any{"type": "string"},
  		"total_amount":   map[string]any{"type": "number"},
  		"line_items": map[string]any{
  			"type": "array",
  			"items": map[string]any{
  				"type":                 "object",
  				"additionalProperties": false,
  				"properties": map[string]any{
  					"description": map[string]any{"type": "string"},
  					"quantity":    map[string]any{"type": "number"},
  					"unit_price":  map[string]any{"type": "number"},
  				},
  				"required": []string{"description", "quantity", "unit_price"},
  			},
  		},
  		"customer_name": map[string]any{"type": "string"},
  	},
  	"required": []string{"invoice_number", "date", "total_amount", "line_items", "customer_name"},
  }

  response, err := client.Messages.New(context.TODO(), anthropic.MessageNewParams{
  	Model:     anthropic.ModelClaudeOpus5_6,
  	MaxTokens: 4096,
  	OutputConfig: anthropic.OutputConfigParam{
  		Format: anthropic.JSONOutputFormatParam{
  			Schema: schema,
  		},
  	},
  	Messages: []anthropic.MessageParam{
  		anthropic.NewUserMessage(anthropic.NewTextBlock(fmt.Sprintf("Extract invoice data from: %s", invoiceText))),
  	},
  })
  if err != nil {
  	log.Fatal(err)
  }
  for _, block := range response.Content {
  	switch variant := block.AsAny().(type) {
  	case anthropic.TextBlock:
  		fmt.Println(variant.Text)
  	}
  }
  ```

  ```java Java
  import com.fasterxml.jackson.annotation.JsonProperty;

  static class LineItem {
      @JsonProperty("description")
      public String description;

      @JsonProperty("quantity")
      public double quantity;

      @JsonProperty("unit_price")
      public double unitPrice;
  }

  static class Invoice {
      @JsonProperty("invoice_number")
      public String invoiceNumber;

      @JsonProperty("date")
      public String date;

      @JsonProperty("total_amount")
      public double totalAmount;

      @JsonProperty("line_items")
      public List<LineItem> lineItems;

      @JsonProperty("customer_name")
      public String customerName;
  }

  void main() {
      AnthropicClient client = AnthropicOkHttpClient.fromEnv();

      String invoiceText = """
          Invoice #12345
          Date: 2024-01-15
          Customer: Acme Corp
          2 widgets at $150.00 each
          1 setup fee at $200.00
          Total: $500.00
          """;

      StructuredMessageCreateParams<Invoice> params = MessageCreateParams.builder()
          .model(Model.CLAUDE_OPUS_5_6)
          .maxTokens(4096L)
          .outputConfig(Invoice.class)
          .addUserMessage("Extract invoice data from: " + invoiceText)
          .build();

      StructuredMessage<Invoice> response = client.messages().create(params);
      Invoice invoice = response.content().stream()
          .flatMap(block -> block.text().stream())
          .findFirst().orElseThrow().text();
      IO.println("Invoice " + invoice.invoiceNumber + ": $" + invoice.totalAmount);
      for (LineItem item : invoice.lineItems) {
          IO.println(item.quantity + " x " + item.description);
      }
  }
  ```

  ```php PHP
  use Anthropic\Lib\Attributes\Constrained;
  use Anthropic\Lib\Concerns\StructuredOutputModelTrait;
  use Anthropic\Lib\Contracts\StructuredOutputModel;

  $client = new Client();

  class LineItem implements StructuredOutputModel
  {
      use StructuredOutputModelTrait;

      public string $description;
      public float $quantity;
      public float $unit_price;
  }

  class Invoice implements StructuredOutputModel
  {
      use StructuredOutputModelTrait;

      public string $invoice_number;
      public string $date;
      public float $total_amount;
      #[Constrained(itemClass: LineItem::class)]
      public array $line_items;
      public string $customer_name;
  }

  $invoiceText = <<<'TEXT'
  Invoice #12345
  Date: 2024-01-15
  Customer: Acme Corp
  2 widgets at $150.00 each
  1 setup fee at $200.00
  Total: $500.00
  TEXT;

  $message = $client->messages->create(
      maxTokens: 4096,
      messages: [
          ['role' => 'user', 'content' => "Extract invoice data from: $invoiceText"]
      ],
      model: 'claude-opus-5-6',
      outputConfig: ['format' => Invoice::class],
  );

  $invoice = $message->parsedOutput();
  if ($invoice instanceof Invoice) {
      echo "Invoice {$invoice->invoice_number}: \${$invoice->total_amount}\n";
      foreach ($invoice->line_items as $item) {
          echo "{$item->quantity} x {$item->description}\n";
      }
  }
  ```

  ```ruby Ruby
  client = Anthropic::Client.new

  class LineItem < Anthropic::BaseModel
    required :description, String
    required :quantity, Float
    required :unit_price, Float
  end

  class Invoice < Anthropic::BaseModel
    required :invoice_number, String
    required :date, String
    required :total_amount, Float
    required :line_items, Anthropic::ArrayOf[LineItem]
    required :customer_name, String
  end

  invoice_text = <<~TEXT
    Invoice #12345
    Date: 2024-01-15
    Customer: Acme Corp
    2 widgets at $150.00 each
    1 setup fee at $200.00
    Total: $500.00
  TEXT

  message = client.messages.create(
    model: Anthropic::Model::CLAUDE_OPUS_5_6,
    max_tokens: 4096,
    output_config: { format: Invoice },
    messages: [
      { role: "user", content: "Extract invoice data from: #{invoice_text}" }
    ]
  )

  invoice = message.parsed_output
  puts "Invoice #{invoice.invoice_number}: $#{invoice.total_amount}"
  invoice.line_items.each { |item| puts "#{item.quantity} x #{item.description}" }
  ```

  ```rust Rust
  // cargo add anthropic schemars serde --features anthropic/schemars,serde/derive
  #[derive(Debug, Deserialize, JsonSchema)]
  struct LineItem {
      description: String,
      quantity: f64,
      unit_price: f64,
  }

  #[derive(Debug, Deserialize, JsonSchema)]
  struct Invoice {
      invoice_number: String,
      date: String,
      total_amount: f64,
      line_items: Vec<LineItem>,
      customer_name: String,
  }

  const INVOICE_TEXT: &str = "\
  Invoice #12345
  Date: 2024-01-15
  Customer: Acme Corp
  2 widgets at $150.00 each
  1 setup fee at $200.00
  Total: $500.00
  ";

  #[tokio::main]
  async fn main() -> anthropic::Result<()> {
      let client = Client::from_env()?;

      let question = MessageParam::user(format!("Extract invoice data from: {INVOICE_TEXT}"));
      let params = MessageCreateParams::builder()
          .model(Model::ClaudeOpus5_6)
          .max_tokens(4096)
          .messages([question])
          .build();
      let response = client.messages().parse::<Invoice>(params).await?;
      println!("{:#?}", response.parsed_output?);
      Ok(())
  }
  ```
</CodeGroup>

## Next steps

<CardGroup cols={2}>
  <Card title="Structured outputs schema rules" icon="check" href="https://platform.claude.com/docs/en/build-with-claude/structured-outputs/schema-rules">
    Supported JSON Schema features, property order, complexity limits, and schema compilation.
  </Card>

  <Card title="Troubleshooting structured outputs" icon="wrench" href="https://platform.claude.com/docs/en/build-with-claude/structured-outputs/troubleshooting">
    Fix cut-off JSON, schema errors, and unexpected values.
  </Card>
</CardGroup>