---
title: Formatting API responses with structured outputs
url: https://platform.claude.com/docs/en/build-with-claude/structured-outputs/format-api-responses
description: Generate an API-ready response body in JSON that matches a schema.
featureMetadata:
  status: stable
  zdr:
    eligibility: qualified
    note: "Restrictions apply to [Covered Models](https://platform.claude.com/docs/en/manage-claude/api-and-data-retention#model-specific-data-retention-requirements). Your prompts and Claude's outputs are not stored. Only the JSON schema is cached, for up to 24 hours since last use. This also covers strict tool use (`strict: true` on tools), which uses the same grammar pipeline."
  supportedModels:
    - claude-fable-5-2
    - claude-mythos-5-2
    - claude-fable-5-1
    - claude-mythos-5-1
    - claude-fable-5
    - claude-mythos-5
    - claude-mythos-preview
    - claude-opus-5-6
    - claude-opus-5-5
    - claude-opus-5
    - claude-sonnet-5-6
    - claude-sonnet-5-5
    - claude-sonnet-5
    - claude-haiku-5-5
    - claude-haiku-4-5-20251001
    - claude-opus-4-8
    - claude-opus-4-7
    - claude-opus-4-6
    - claude-sonnet-4-6
    - claude-opus-4-5-20251101
  supportedPlatforms:
    Claude API: stable
    Amazon Bedrock: stable
    Amazon Bedrock (bedrock-runtime): stable
    Claude Platform on AWS: stable
    Claude Models on Google Cloud (Anthropic managed): stable
    Claude Models on Google Cloud (Google managed): stable
    Microsoft Foundry: stable
---

[Structured outputs](https://platform.claude.com/docs/en/build-with-claude/structured-outputs) make Claude’s response follow a JSON schema that you send with the request. Use them when Claude’s answer needs the format of an API response.

## Generate an API-ready response

This request asks for a response body with `status`, `data`, `errors`, and `metadata` fields:

<CodeGroup>
  <CodeGroupItem>
    This request sends the access token from your [CLI sign-in](https://platform.claude.com/docs/en/manage-claude/authentication#sign-in-with-the-cli). A workload, such as a CI job, uses a token from [Workload Identity Federation](https://platform.claude.com/docs/en/manage-claude/workload-identity-federation#authenticate-from-your-workload) instead. If you have a Developer API key, [send the key in place of the token](https://platform.claude.com/docs/en/manage-claude/api-keys#run-the-docs-samples-with-a-key).

    ```bash cURL
    curl https://api.anthropic.com/v1/messages \
      -H "content-type: application/json" \
      -H "Authorization: Bearer $(ant auth print-credentials --access-token)" \
      -H "anthropic-version: 2026-10-21" \
      -d '{
        "model": "claude-opus-5-6",
        "max_tokens": 1024,
        "messages": [
          {
            "role": "user",
            "content": "Write an API response: request req_2abc3def has an invalid email."
          }
        ],
        "output_config": {
          "format": {
            "type": "json_schema",
            "schema": {
              "type": "object",
              "properties": {
                "status": {"type": "string"},
                "data": {
                  "type": "object",
                  "properties": {"message": {"type": "string"}},
                  "required": ["message"],
                  "additionalProperties": false
                },
                "errors": {
                  "type": "array",
                  "items": {
                    "type": "object",
                    "properties": {
                      "code": {"type": "string"},
                      "detail": {"type": "string"}
                    },
                    "required": ["code", "detail"],
                    "additionalProperties": false
                  }
                },
                "metadata": {
                  "type": "object",
                  "properties": {"request_id": {"type": "string"}},
                  "required": ["request_id"],
                  "additionalProperties": false
                }
              },
              "required": ["status", "data", "metadata"],
              "additionalProperties": false
            }
          }
        }
      }'
    ```
  </CodeGroupItem>

  ```bash CLI
  ant messages create <<'YAML'
  model: claude-opus-5-6
  max_tokens: 1024
  output_config:
    format:
      type: json_schema
      schema:
        type: object
        properties:
          status:
            type: string
          data:
            type: object
            properties:
              message:
                type: string
            required:
              - message
            additionalProperties: false
          errors:
            type: array
            items:
              type: object
              properties:
                code:
                  type: string
                detail:
                  type: string
              required:
                - code
                - detail
              additionalProperties: false
          metadata:
            type: object
            properties:
              request_id:
                type: string
            required:
              - request_id
            additionalProperties: false
        required:
          - status
          - data
          - metadata
        additionalProperties: false
  messages:
    - role: user
      content: "Write an API response: request req_2abc3def has an invalid email."
  YAML
  ```

  ```python Python
  from pydantic import BaseModel

  client = Anthropic()


  class Payload(BaseModel):
      message: str


  class APIError(BaseModel):
      code: str
      detail: str


  class Metadata(BaseModel):
      request_id: str


  class APIResponse(BaseModel):
      status: str
      data: Payload
      errors: list[APIError] | None = None
      metadata: Metadata


  response = client.messages.parse(
      model="claude-opus-5-6",
      max_tokens=1024,
      output_format=APIResponse,
      messages=[
          {
              "role": "user",
              "content": "Write an API response: request req_2abc3def has an invalid email.",
          }
      ],
  )

  print(response.parsed_output)
  ```

  ```typescript TypeScript
  import { z } from "zod";
  import { zodOutputFormat } from "@anthropic-ai/sdk/helpers/zod";

  const client = new Anthropic();

  const APIResponseSchema = z.object({
    status: z.string(),
    data: z.object({ message: z.string() }),
    errors: z.array(z.object({ code: z.string(), detail: z.string() })).optional(),
    metadata: z.object({ request_id: z.string() })
  });

  const response = await client.messages.parse({
    model: "claude-opus-5-6",
    max_tokens: 1024,
    output_config: { format: zodOutputFormat(APIResponseSchema) },
    messages: [
      {
        role: "user",
        content: "Write an API response: request req_2abc3def has an invalid email."
      }
    ]
  });

  console.log(response.parsed_output);
  ```

  ```csharp C#
  AnthropicClient client = new();

  var parameters = new MessageCreateParams
  {
      Model = Model.ClaudeOpus5_6,
      MaxTokens = 1024,
      Messages =
      [
          new UserMessageParam
          {
              Content = "Write an API response: request req_2abc3def has an invalid email.",
          },
      ],
      OutputConfig = new OutputConfig
      {
          Format = new JsonOutputFormat
          {
              Schema = new Dictionary<string, JsonElement>
              {
                  ["type"] = JsonSerializer.SerializeToElement("object"),
                  ["properties"] = JsonSerializer.SerializeToElement(new
                  {
                      status = new { type = "string" },
                      data = new
                      {
                          type = "object",
                          properties = new { message = new { type = "string" } },
                          required = new[] { "message" },
                          additionalProperties = false,
                      },
                      errors = new
                      {
                          type = "array",
                          items = new
                          {
                              type = "object",
                              properties = new
                              {
                                  code = new { type = "string" },
                                  detail = new { type = "string" },
                              },
                              required = new[] { "code", "detail" },
                              additionalProperties = false,
                          },
                      },
                      metadata = new
                      {
                          type = "object",
                          properties = new { request_id = new { type = "string" } },
                          required = new[] { "request_id" },
                          additionalProperties = false,
                      },
                  }),
                  ["required"] = JsonSerializer.SerializeToElement(new[] { "status", "data", "metadata" }),
                  ["additionalProperties"] = JsonSerializer.SerializeToElement(false),
              },
          },
      },
  };

  var message = await client.Messages.Create(parameters);
  Console.WriteLine(message);
  ```

  ```go Go
  client := anthropic.NewClient()

  response, err := client.Messages.New(context.TODO(), anthropic.MessageNewParams{
  	Model:     anthropic.ModelClaudeOpus5_6,
  	MaxTokens: 1024,
  	OutputConfig: anthropic.OutputConfigParam{
  		Format: anthropic.JSONOutputFormatParam{
  			Schema: map[string]any{
  				"type":                 "object",
  				"additionalProperties": false,
  				"properties": map[string]any{
  					"status": map[string]any{
  						"type": "string",
  					},
  					"data": map[string]any{
  						"type":                 "object",
  						"additionalProperties": false,
  						"properties": map[string]any{
  							"message": map[string]any{"type": "string"},
  						},
  						"required": []string{"message"},
  					},
  					"errors": map[string]any{
  						"type": "array",
  						"items": map[string]any{
  							"type":                 "object",
  							"additionalProperties": false,
  							"properties": map[string]any{
  								"code":   map[string]any{"type": "string"},
  								"detail": map[string]any{"type": "string"},
  							},
  							"required": []string{"code", "detail"},
  						},
  					},
  					"metadata": map[string]any{
  						"type":                 "object",
  						"additionalProperties": false,
  						"properties": map[string]any{
  							"request_id": map[string]any{"type": "string"},
  						},
  						"required": []string{"request_id"},
  					},
  				},
  				"required": []string{"status", "data", "metadata"},
  			},
  		},
  	},
  	Messages: []anthropic.MessageParam{
  		anthropic.NewUserMessage(anthropic.NewTextBlock(
  			"Write an API response: request req_2abc3def has an invalid email.",
  		)),
  	},
  })
  if err != nil {
  	log.Fatal(err)
  }
  for _, block := range response.Content {
  	switch variant := block.AsAny().(type) {
  	case anthropic.TextBlock:
  		fmt.Println(variant.Text)
  	}
  }
  ```

  ```java Java
  import com.fasterxml.jackson.annotation.JsonProperty;

  static class Payload {
      @JsonProperty("message")
      public String message;
  }

  static class APIError {
      @JsonProperty("code")
      public String code;

      @JsonProperty("detail")
      public String detail;
  }

  static class Metadata {
      @JsonProperty("request_id")
      public String requestId;
  }

  static class APIResponse {
      @JsonProperty("status")
      public String status;

      @JsonProperty("data")
      public Payload data;

      @JsonProperty("errors")
      public List<APIError> errors;

      @JsonProperty("metadata")
      public Metadata metadata;
  }

  void main() {
      AnthropicClient client = AnthropicOkHttpClient.fromEnv();

      StructuredMessageCreateParams<APIResponse> params = MessageCreateParams.builder()
          .model(Model.CLAUDE_OPUS_5_6)
          .maxTokens(1024L)
          .outputConfig(APIResponse.class)
          .addUserMessage("Write an API response: request req_2abc3def has an invalid email.")
          .build();

      StructuredMessage<APIResponse> response = client.messages().create(params);
      APIResponse result = response.content().stream()
          .flatMap(block -> block.text().stream())
          .findFirst().orElseThrow().text();
      IO.println(result.status + ": " + result.data.message);
  }
  ```

  ```php PHP
  use Anthropic\Lib\Attributes\Constrained;
  use Anthropic\Lib\Concerns\StructuredOutputModelTrait;
  use Anthropic\Lib\Contracts\StructuredOutputModel;

  $client = new Client();

  class Payload implements StructuredOutputModel
  {
      use StructuredOutputModelTrait;

      public string $message;
  }

  class APIError implements StructuredOutputModel
  {
      use StructuredOutputModelTrait;

      public string $code;
      public string $detail;
  }

  class Metadata implements StructuredOutputModel
  {
      use StructuredOutputModelTrait;

      public string $request_id;
  }

  class APIResponse implements StructuredOutputModel
  {
      use StructuredOutputModelTrait;

      public string $status;
      public Payload $data;
      #[Constrained(itemClass: APIError::class)]
      public ?array $errors;
      public Metadata $metadata;
  }

  $message = $client->messages->create(
      maxTokens: 1024,
      messages: [
          [
              'role' => 'user',
              'content' => 'Write an API response: request req_2abc3def has an invalid email.',
          ],
      ],
      model: 'claude-opus-5-6',
      outputConfig: ['format' => APIResponse::class],
  );

  $result = $message->parsedOutput();
  if ($result instanceof APIResponse) {
      echo "{$result->status}: {$result->data->message}\n";
  }
  ```

  ```ruby Ruby
  client = Anthropic::Client.new

  class Payload < Anthropic::BaseModel
    required :message, String
  end

  class APIError < Anthropic::BaseModel
    required :code, String
    required :detail, String
  end

  class Metadata < Anthropic::BaseModel
    required :request_id, String
  end

  class APIResponse < Anthropic::BaseModel
    required :status, String
    required :data, Payload
    optional :errors, Anthropic::ArrayOf[APIError]
    required :metadata, Metadata
  end

  message = client.messages.create(
    model: Anthropic::Model::CLAUDE_OPUS_5_6,
    max_tokens: 1024,
    output_config: { format: APIResponse },
    messages: [
      { role: "user", content: "Write an API response: request req_2abc3def has an invalid email." }
    ]
  )
  puts message.parsed_output
  ```

  ```rust Rust
  // cargo add anthropic schemars serde --features anthropic/schemars,serde/derive
  #[derive(Debug, Deserialize, JsonSchema)]
  struct Payload {
      message: String,
  }

  #[derive(Debug, Deserialize, JsonSchema)]
  struct ApiError {
      code: String,
      detail: String,
  }

  #[derive(Debug, Deserialize, JsonSchema)]
  struct Metadata {
      request_id: String,
  }

  #[derive(Debug, Deserialize, JsonSchema)]
  struct ApiResponse {
      status: String,
      data: Payload,
      errors: Option<Vec<ApiError>>,
      metadata: Metadata,
  }

  #[tokio::main]
  async fn main() -> anthropic::Result<()> {
      let client = Client::from_env()?;

      let question =
          MessageParam::user("Write an API response: request req_2abc3def has an invalid email.");
      let params = MessageCreateParams::builder()
          .model(Model::ClaudeOpus5_6)
          .max_tokens(1024)
          .messages([question])
          .build();
      let response = client.messages().parse::<ApiResponse>(params).await?;
      println!("{:#?}", response.parsed_output?);
      Ok(())
  }
  ```
</CodeGroup>

## Next steps

<CardGroup cols={2}>
  <Card title="Structured outputs schema rules" icon="check" href="https://platform.claude.com/docs/en/build-with-claude/structured-outputs/schema-rules">
    Supported JSON Schema features, property order, complexity limits, and schema compilation.
  </Card>

  <Card title="Troubleshooting structured outputs" icon="wrench" href="https://platform.claude.com/docs/en/build-with-claude/structured-outputs/troubleshooting">
    Fix cut-off JSON, schema errors, and unexpected values.
  </Card>
</CardGroup>