---
title: Using a raw JSON schema for structured outputs
url: https://platform.claude.com/docs/en/build-with-claude/structured-outputs/raw-json-schema
description: Send a JSON schema from a file, an OpenAPI spec, or code that builds it at runtime.
featureMetadata:
  status: stable
  zdr:
    eligibility: qualified
    note: "Restrictions apply to [Covered Models](https://platform.claude.com/docs/en/manage-claude/api-and-data-retention#model-specific-data-retention-requirements). Your prompts and Claude's outputs are not stored. Only the JSON schema is cached, for up to 24 hours since last use. This also covers strict tool use (`strict: true` on tools), which uses the same grammar pipeline."
  supportedModels:
    - claude-fable-5-2
    - claude-mythos-5-2
    - claude-fable-5-1
    - claude-mythos-5-1
    - claude-fable-5
    - claude-mythos-5
    - claude-mythos-preview
    - claude-opus-5-6
    - claude-opus-5-5
    - claude-opus-5
    - claude-sonnet-5-6
    - claude-sonnet-5-5
    - claude-sonnet-5
    - claude-haiku-5-5
    - claude-haiku-4-5-20251001
    - claude-opus-4-8
    - claude-opus-4-7
    - claude-opus-4-6
    - claude-sonnet-4-6
    - claude-opus-4-5-20251101
  supportedPlatforms:
    Claude API: stable
    Amazon Bedrock: stable
    Amazon Bedrock (bedrock-runtime): stable
    Claude Platform on AWS: stable
    Claude Models on Google Cloud (Anthropic managed): stable
    Claude Models on Google Cloud (Google managed): stable
    Microsoft Foundry: stable
---

[Structured outputs](https://platform.claude.com/docs/en/build-with-claude/structured-outputs) make Claude’s response follow a JSON schema that you send with the request. Send the schema as plain JSON when it comes from a file, an OpenAPI spec, or code that builds it at runtime, and not from a type in your language.

## Pass the schema in the request

Set `additionalProperties` to `false` on every object, and remove any [unsupported features](https://platform.claude.com/docs/en/build-with-claude/structured-outputs/schema-rules#unsupported-features), which return a 400 error. Also remove [keywords that aren’t part of JSON Schema](https://platform.claude.com/docs/en/build-with-claude/structured-outputs/schema-rules#schema-keywords), such as OpenAPI’s `nullable`. Then, pass the schema in `output_config.format`:

<Tabs>
  <Tab title="cURL">
    This request sends the access token from your [CLI sign-in](https://platform.claude.com/docs/en/manage-claude/authentication#sign-in-with-the-cli). A workload, such as a CI job, uses a token from [Workload Identity Federation](https://platform.claude.com/docs/en/manage-claude/workload-identity-federation#authenticate-from-your-workload) instead. If you have a Developer API key, [send the key in place of the token](https://platform.claude.com/docs/en/manage-claude/api-keys#run-the-docs-samples-with-a-key).

    ```bash
    curl https://api.anthropic.com/v1/messages \
      -H "content-type: application/json" \
      -H "Authorization: Bearer $(ant auth print-credentials --access-token)" \
      -H "anthropic-version: 2026-10-21" \
      -d '{
        "model": "claude-opus-5-6",
        "max_tokens": 1024,
        "messages": [
          {
            "role": "user",
            "content": "Extract the key information from this email: John Smith (john@example.com) is interested in our Enterprise plan and wants to schedule a demo for next Tuesday at 2pm."
          }
        ],
        "output_config": {
          "format": {
            "type": "json_schema",
            "schema": {
              "type": "object",
              "properties": {
                "name": {"type": "string"},
                "email": {"type": "string"},
                "plan_interest": {"type": "string"},
                "demo_requested": {"type": "boolean"}
              },
              "required": ["name", "email", "plan_interest", "demo_requested"],
              "additionalProperties": false
            }
          }
        }
      }'
    ```

    Claude returns JSON like this in the response’s text content block:

    ```json Output
    {
      "name": "John Smith",
      "email": "john@example.com",
      "plan_interest": "Enterprise",
      "demo_requested": true
    }
    ```
  </Tab>

  <Tab title="CLI">
    ```bash
    ant messages create <<'YAML'
    model: claude-opus-5-6
    max_tokens: 1024
    messages:
      - role: user
        content: >-
          Extract the key information from this email: John Smith
          (john@example.com) is interested in our Enterprise plan and wants
          to schedule a demo for next Tuesday at 2pm.
    output_config:
      format:
        type: json_schema
        schema:
          type: object
          properties:
            name: {type: string}
            email: {type: string}
            plan_interest: {type: string}
            demo_requested: {type: boolean}
          required: [name, email, plan_interest, demo_requested]
          additionalProperties: false
    YAML
    ```

    Claude returns JSON like this in the response’s text content block:

    ```json Output
    {
      "name": "John Smith",
      "email": "john@example.com",
      "plan_interest": "Enterprise",
      "demo_requested": true
    }
    ```
  </Tab>

  <Tab title="Python">
    ```python
    client = anthropic.Anthropic()

    response = client.messages.create(
        model="claude-opus-5-6",
        max_tokens=1024,
        messages=[
            {
                "role": "user",
                "content": (
                    "Extract the key information from this email: "
                    "John Smith (john@example.com) is interested in our Enterprise plan "
                    "and wants to schedule a demo for next Tuesday at 2pm."
                ),
            }
        ],
        output_config={
            "format": {
                "type": "json_schema",
                "schema": {
                    "type": "object",
                    "properties": {
                        "name": {"type": "string"},
                        "email": {"type": "string"},
                        "plan_interest": {"type": "string"},
                        "demo_requested": {"type": "boolean"},
                    },
                    "required": ["name", "email", "plan_interest", "demo_requested"],
                    "additionalProperties": False,
                },
            }
        },
    )
    text = next(block.text for block in response.content if block.type == "text")
    contact = json.loads(text)
    print(contact)
    ```

    The previous example outputs:

    ```text Output wrap
    {'name': 'John Smith', 'email': 'john@example.com', 'plan_interest': 'Enterprise', 'demo_requested': True}
    ```

    To move [constraints not supported by the API](https://platform.claude.com/docs/en/build-with-claude/structured-outputs/schema-rules#json-schema-limitations) into field descriptions, pass the schema through `transform_schema()` from the `anthropic` package before sending it, and edit the result if you need to. `transform_schema()` also accepts a Pydantic model. Unlike `client.messages.parse()`, it returns the transformed schema rather than sending it.
  </Tab>

  <Tab title="TypeScript">
    ```typescript
    import { jsonSchemaOutputFormat } from "@anthropic-ai/sdk/helpers/json-schema";

    const client = new Anthropic();

    const response = await client.messages.parse({
      model: "claude-opus-5-6",
      max_tokens: 1024,
      messages: [
        {
          role: "user",
          content:
            "Extract the key information from this email: " +
            "John Smith (john@example.com) is interested in our Enterprise plan " +
            "and wants to schedule a demo for next Tuesday at 2pm."
        }
      ],
      output_config: {
        format: jsonSchemaOutputFormat({
          type: "object",
          properties: {
            name: { type: "string" },
            email: { type: "string" },
            plan_interest: { type: "string" },
            demo_requested: { type: "boolean" }
          },
          required: ["name", "email", "plan_interest", "demo_requested"],
          additionalProperties: false
        } as const)
      }
    });

    // response.parsed_output is typed as
    // { name: string; email: string; plan_interest: string; demo_requested: boolean } | null
    console.log(response.parsed_output);
    ```

    Use `jsonSchemaOutputFormat()` to pass a plain JSON schema to `parse()`, without installing Zod. The API returns a response that conforms to the schema, and if you declare the schema with `as const`, TypeScript automatically infers the type for `parsed_output` according to your schema. For an imported or generated schema, `parsed_output` is typed as `unknown`.

    By default, the helper [transforms the schema](https://platform.claude.com/docs/en/build-with-claude/structured-outputs/sdk-helpers#how-sdk-transformation-works) the same way `zodOutputFormat()` does. Pass `{ transform: false }` as the second argument to send it unchanged. Unlike `zodOutputFormat()`, it doesn’t validate the response, so it doesn’t catch violations of [constraints not supported by the API](https://platform.claude.com/docs/en/build-with-claude/structured-outputs/schema-rules#json-schema-limitations), such as `minimum`.

    The previous example outputs:

    ```text Output wrap
    {
      name: 'John Smith',
      email: 'john@example.com',
      plan_interest: 'Enterprise',
      demo_requested: true
    }
    ```
  </Tab>

  <Tab title="C#">
    ```csharp
    using System.Text.Json;
    using Anthropic;
    using Anthropic.Models.Messages;

    var client = new AnthropicClient();

    var response = await client.Messages.Create(new MessageCreateParams
    {
        Model = Model.ClaudeOpus5_6,
        MaxTokens = 1024,
        Messages = [
            new UserMessageParam
            {
                Content = "Extract the key information from this email: "
                    + "John Smith (john@example.com) is interested in our Enterprise plan "
                    + "and wants to schedule a demo for next Tuesday at 2pm."
            }
        ],
        OutputConfig = new OutputConfig
        {
            Format = new JsonOutputFormat
            {
                Schema = new Dictionary<string, JsonElement>
                {
                    ["type"] = JsonSerializer.SerializeToElement("object"),
                    ["properties"] = JsonSerializer.SerializeToElement(new
                    {
                        name = new { type = "string" },
                        email = new { type = "string" },
                        plan_interest = new { type = "string" },
                        demo_requested = new { type = "boolean" },
                    }),
                    ["required"] = JsonSerializer.SerializeToElement(
                        new[] { "name", "email", "plan_interest", "demo_requested" }),
                    ["additionalProperties"] = JsonSerializer.SerializeToElement(false),
                },
            },
        },
    });

    if (response.Content.Select(block => block.Value).OfType<TextBlock>().FirstOrDefault() is { } textBlock)
    {
        var contact = JsonSerializer.Deserialize<JsonElement>(textBlock.Text);
        Console.WriteLine(contact);
    }
    ```

    The previous example outputs:

    ```json Output
    {"name":"John Smith","email":"john@example.com","plan_interest":"Enterprise","demo_requested":true}
    ```
  </Tab>

  <Tab title="Go">
    ```go
    type ContactInfo struct {
    	Name          string `json:"name"`
    	Email         string `json:"email"`
    	PlanInterest  string `json:"plan_interest"`
    	DemoRequested bool   `json:"demo_requested"`
    }

    func main() {
    	client := anthropic.NewClient()

    	message, _ := client.Messages.New(context.TODO(), anthropic.MessageNewParams{
    		Model:     anthropic.ModelClaudeOpus5_6,
    		MaxTokens: 1024,
    		Messages: []anthropic.MessageParam{
    			anthropic.NewUserMessage(anthropic.NewTextBlock(
    				"Extract the key information from this email: " +
    					"John Smith (john@example.com) is interested in our Enterprise plan " +
    					"and wants to schedule a demo for next Tuesday at 2pm.",
    			)),
    		},
    		OutputConfig: anthropic.OutputConfigParam{
    			Format: anthropic.JSONOutputFormatParam{
    				Schema: map[string]any{
    					"type": "object",
    					"properties": map[string]any{
    						"name":           map[string]string{"type": "string"},
    						"email":          map[string]string{"type": "string"},
    						"plan_interest":  map[string]string{"type": "string"},
    						"demo_requested": map[string]string{"type": "boolean"},
    					},
    					"required":             []string{"name", "email", "plan_interest", "demo_requested"},
    					"additionalProperties": false,
    				},
    			},
    		},
    	})

    	for _, block := range message.Content {
    		switch variant := block.AsAny().(type) {
    		case anthropic.TextBlock:
    			var contact ContactInfo
    			json.Unmarshal([]byte(variant.Text), &contact)
    			fmt.Printf("%#v\n", contact)
    		}
    	}
    }
    ```

    The previous example outputs:

    ```text Output wrap
    main.ContactInfo{Name:"John Smith", Email:"john@example.com", PlanInterest:"Enterprise", DemoRequested:true}
    ```

    To have the SDK transform a map schema, pass it through `BetaJSONSchemaOutputFormat()` on the beta API.
  </Tab>

  <Tab title="Java">
    ```java
    import com.anthropic.core.JsonValue;
    import com.anthropic.models.messages.JsonOutputFormat;
    // ...
    import com.anthropic.models.messages.OutputConfig;
    import com.fasterxml.jackson.databind.JsonNode;
    import com.fasterxml.jackson.databind.ObjectMapper;

    void main() throws Exception {
        AnthropicClient client = AnthropicOkHttpClient.fromEnv();

        Map<String, Object> properties = new LinkedHashMap<>();
        properties.put("name", Map.of("type", "string"));
        properties.put("email", Map.of("type", "string"));
        properties.put("plan_interest", Map.of("type", "string"));
        properties.put("demo_requested", Map.of("type", "boolean"));

        JsonOutputFormat.Schema schema = JsonOutputFormat.Schema.builder()
            .putAdditionalProperty("type", JsonValue.from("object"))
            .putAdditionalProperty("properties", JsonValue.from(properties))
            .putAdditionalProperty("required", JsonValue.from(
                List.of("name", "email", "plan_interest", "demo_requested")))
            .putAdditionalProperty("additionalProperties", JsonValue.from(false))
            .build();

        OutputConfig outputConfig = OutputConfig.builder()
            .format(JsonOutputFormat.builder()
                .schema(schema)
                .build())
            .build();

        MessageCreateParams createParams = MessageCreateParams.builder()
            .model(Model.CLAUDE_OPUS_5_6)
            .maxTokens(1024)
            .outputConfig(outputConfig)
            .addUserMessage("Extract the key information from this email: "
                + "John Smith (john@example.com) is interested in our Enterprise plan "
                + "and wants to schedule a demo for next Tuesday at 2pm.")
            .build();

        String json = client.messages().create(createParams).content().stream()
            .flatMap(contentBlock -> contentBlock.text().stream())
            .findFirst()
            .orElseThrow()
            .text();

        JsonNode contact = new ObjectMapper().readTree(json);
        IO.println(contact);
    }
    ```

    The previous example outputs:

    ```json Output
    {"name":"John Smith","email":"john@example.com","plan_interest":"Enterprise","demo_requested":true}
    ```

    For a more extensive example that builds a nested schema with arrays and descriptions, see [`StructuredOutputsRawExample.java`](https://github.com/anthropics/anthropic-sdk-java/blob/main/anthropic-java-example/src/main/java/com/anthropic/example/StructuredOutputsRawExample.java) in the SDK repository.
  </Tab>

  <Tab title="PHP">
    ```php
    use Anthropic\Messages\OutputConfig;
    use Anthropic\Messages\JSONOutputFormat;

    $client = new Client();

    $message = $client->messages->create(
        maxTokens: 1024,
        messages: [
            [
                'role' => 'user',
                'content' => 'Extract the key information from this email: '
                    . 'John Smith (john@example.com) is interested in our Enterprise plan '
                    . 'and wants to schedule a demo for next Tuesday at 2pm.',
            ],
        ],
        model: 'claude-opus-5-6',
        outputConfig: OutputConfig::with(format: JSONOutputFormat::with(schema: [
            'type' => 'object',
            'properties' => [
                'name' => ['type' => 'string'],
                'email' => ['type' => 'string'],
                'plan_interest' => ['type' => 'string'],
                'demo_requested' => ['type' => 'boolean'],
            ],
            'required' => ['name', 'email', 'plan_interest', 'demo_requested'],
            'additionalProperties' => false,
        ])),
    );

    $textBlock = array_find($message->content, static fn ($block): bool => $block instanceof \Anthropic\Messages\TextBlock)
        ?? throw new \RuntimeException('Expected a text block in the response.');
    $contact = json_decode($textBlock->text, associative: true);
    var_dump($contact);
    ```

    Pass the schema as an associative array to `JSONOutputFormat::with()` inside `OutputConfig::with()`, and decode the response with `json_decode()`.

    The previous example outputs:

    ```text Output wrap
    array(4) {
      ["name"]=>
      string(10) "John Smith"
      ["email"]=>
      string(16) "john@example.com"
      ["plan_interest"]=>
      string(10) "Enterprise"
      ["demo_requested"]=>
      bool(true)
    }
    ```
  </Tab>

  <Tab title="Ruby">
    ```ruby
    client = Anthropic::Client.new

    response = client.messages.create(
      model: Anthropic::Model::CLAUDE_OPUS_5_6,
      max_tokens: 1024,
      messages: [
        {
          role: "user",
          content: "Extract the key information from this email: " \
            "John Smith (john@example.com) is interested in our Enterprise plan " \
            "and wants to schedule a demo for next Tuesday at 2pm."
        }
      ],
      output_config: {
        format: {
          type: "json_schema",
          schema: {
            type: "object",
            properties: {
              name: { type: "string" },
              email: { type: "string" },
              plan_interest: { type: "string" },
              demo_requested: { type: "boolean" }
            },
            required: ["name", "email", "plan_interest", "demo_requested"],
            additionalProperties: false
          }
        }
      }
    )

    text = response.content.find { it.type == :text }.text
    contact = JSON.parse(text)
    p contact
    ```

    The previous example outputs:

    ```text Output wrap
    {"name" => "John Smith", "email" => "john@example.com", "plan_interest" => "Enterprise", "demo_requested" => true}
    ```
  </Tab>

  <Tab title="Rust">
    ```rust
    use anthropic::{
        Client,
        types::messages::{JsonOutputFormat, MessageCreateParams, MessageParam, Model, OutputConfig},
    };
    use serde_json::{Value, json};

    #[tokio::main]
    async fn main() -> anthropic::Result<()> {
        let client = Client::from_env()?;

        let format = JsonOutputFormat::new(json!({
            "type": "object",
            "properties": {
                "name": { "type": "string" },
                "email": { "type": "string" },
                "plan_interest": { "type": "string" },
                "demo_requested": { "type": "boolean" },
            },
            "required": ["name", "email", "plan_interest", "demo_requested"],
            "additionalProperties": false,
        }));

        let prompt = "Extract the key information from this email: \
            John Smith (john@example.com) is interested in our Enterprise plan \
            and wants to schedule a demo for next Tuesday at 2pm.";
        let question = MessageParam::user(prompt);
        let params = MessageCreateParams::builder()
            .model(Model::ClaudeOpus5_6)
            .max_tokens(1024)
            .messages([question])
            .output_config(OutputConfig::new().format(format))
            .build();
        let response = client.messages().create(params).await?;

        let contact: Value = response.parse_output()?;
        println!("{contact:#}");
        Ok(())
    }
    ```

    The previous example outputs:

    ```json Output
    {
      "name": "John Smith",
      "email": "john@example.com",
      "plan_interest": "Enterprise",
      "demo_requested": true
    }
    ```

    To move [constraints not supported by the API](https://platform.claude.com/docs/en/build-with-claude/structured-outputs/schema-rules#json-schema-limitations) into field descriptions, pass the schema through `anthropic::json_schema::transform()` before sending it.
  </Tab>
</Tabs>

## Next steps

<CardGroup cols={2}>
  <Card title="Structured outputs schema rules" icon="check" href="https://platform.claude.com/docs/en/build-with-claude/structured-outputs/schema-rules">
    Supported JSON Schema features, property order, complexity limits, and schema compilation.
  </Card>

  <Card title="Structured outputs SDK helpers" icon="terminal" href="https://platform.claude.com/docs/en/build-with-claude/structured-outputs/sdk-helpers">
    How the SDKs transform schemas, and the Java, PHP, and Ruby options.
  </Card>
</CardGroup>
