---
title: Structured outputs on Claude 5.5 and earlier
url: https://platform.claude.com/docs/en/build-with-claude/structured-outputs/earlier-models
description: How responses, schema rules, complexity limits, and schema caching differ for structured outputs on Claude 5.5 and earlier models.
featureMetadata:
  status: stable
  zdr:
    eligibility: qualified
    note: "Restrictions apply to [Covered Models](https://platform.claude.com/docs/en/manage-claude/api-and-data-retention#model-specific-data-retention-requirements). Your prompts and Claude's outputs are not stored. Only the JSON schema is cached, for up to 24 hours since last use. This also covers strict tool use (`strict: true` on tools), which uses the same grammar pipeline."
  supportedModels:
    - claude-fable-5-2
    - claude-mythos-5-2
    - claude-fable-5-1
    - claude-mythos-5-1
    - claude-fable-5
    - claude-mythos-5
    - claude-mythos-preview
    - claude-opus-5-6
    - claude-opus-5-5
    - claude-opus-5
    - claude-sonnet-5-6
    - claude-sonnet-5-5
    - claude-sonnet-5
    - claude-haiku-5-5
    - claude-haiku-4-5-20251001
    - claude-opus-4-8
    - claude-opus-4-7
    - claude-opus-4-6
    - claude-sonnet-4-6
    - claude-opus-4-5-20251101
  supportedPlatforms:
    Claude API: stable
    Amazon Bedrock: stable
    Amazon Bedrock (bedrock-runtime): stable
    Claude Platform on AWS: stable
    Claude Models on Google Cloud (Anthropic managed): stable
    Claude Models on Google Cloud (Google managed): stable
    Microsoft Foundry: stable
---

This page covers Claude Mythos Preview and every model with a version number of 5.5 or lower, such as Claude Haiku 5.5 and Claude Fable 5.2.

## Responses

Responses differ in these ways:

* **Stop reason:** These models don’t return `schema_enforcement_failed`.
* **Enum values:** The capitalization of a value can differ from your schema. See [Enum value capitalization](https://platform.claude.com/docs/en/build-with-claude/structured-outputs/earlier-models#enum-value-casing).
* **Optional properties:** Claude can [skip an optional property](https://platform.claude.com/docs/en/build-with-claude/structured-outputs/earlier-models#property-ordering) that your schema lists before a required one, even when your input has a value for it.
* **Streaming:** Structured outputs stream in smaller pieces than on later models.

### Enum value capitalization

Compare enum values case-insensitively, and avoid enum values that differ only in capitalization.

Structured outputs don’t guarantee the capitalization of string `enum` and `const` values. Claude might return a value that differs from your schema only in capitalization, typically in the first letter of a word following a space. For example, given this schema:

```json
{
  "type": "string",
  "enum": ["Conversation Topic 1", "Conversation Topic 2", "Conversation topic 3"]
}
```

The output might contain `"Conversation Topic 3"` (capital “T”) even though that exact value isn’t in the enum. The response completes normally, with no error and no special `stop_reason`. This applies to both JSON outputs and strict tool use.

### Property ordering

Claude writes properties in the order that your schema lists them, whether they’re required or optional. It can skip an optional property, and it can’t go back to that property after it writes a later one.

In this schema, the optional `notes` comes before the required properties:

```json
{
  "type": "object",
  "properties": {
    "notes": { "type": "string" },
    "name": { "type": "string" },
    "email": { "type": "string" },
    "age": { "type": "integer" }
  },
  "required": ["name", "email"],
  "additionalProperties": false
}
```

If Claude starts with `name`, the output can’t include `notes`, even when your input has a value for it. The request still succeeds:

```json
{
  "name": "John Smith",
  "email": "john@example.com",
  "age": 35
}
```

To avoid a lost value, mark all properties as required, and allow `null` for a value that your input might lack. Each property that allows `null` counts toward the [limit on union types](https://platform.claude.com/docs/en/build-with-claude/structured-outputs/earlier-models#complexity-limits). If you keep optional properties, list them after the required ones.

## Schema rules

The [JSON Schema limitations](https://platform.claude.com/docs/en/build-with-claude/structured-outputs/schema-rules#json-schema-limitations) apply, with these differences:

* **Nonstandard keywords:** These models accept most [keywords that aren’t part of JSON Schema](https://platform.claude.com/docs/en/build-with-claude/structured-outputs/schema-rules#schema-keywords), such as OpenAPI’s `nullable`. Don’t rely on them, because later models return an error.
* **Enum values:** The output can differ from an `enum` or `const` value in [capitalization](https://platform.claude.com/docs/en/build-with-claude/structured-outputs/earlier-models#enum-value-casing).
* **References to the root schema:** The API accepts `"$ref": "#"` outside `$defs` and `definitions`, but Claude can’t nest a value there. The output has an empty or invalid value, with no error.

### Complexity limits

These limits apply along with the [additional internal limits](https://platform.claude.com/docs/en/build-with-claude/structured-outputs/schema-rules#additional-internal-limits):

| Limit | Value | Description |
| ----- | ----- | ----- |
| Strict tools per request | 20 | Maximum number of tools with `strict: true`. Non-strict tools don’t count toward this limit. |
| Optional parameters | 24 | Total optional parameters across all strict tool schemas and JSON output schemas. Each parameter not listed in `required` counts toward this limit. |
| Parameters with union types | 16 | Total parameters that use `anyOf` or type arrays (for example, `"type": ["string", "null"]`) across all strict schemas. These are especially expensive because they create exponential compilation cost. |

These limits apply to the combined total across all strict schemas in a single request. For example, four strict tools with six optional parameters each reach the 24-parameter limit, even though no single tool seems complex.

If a request reaches the limit on optional parameters or returns `Schema is too complex for compilation.`, make parameters `required` where possible. Each optional parameter roughly doubles a portion of the grammar’s state space. If a parameter always has a reasonable default, consider making it required and having Claude provide that default explicitly. For other ways to simplify a schema, see [The schema is too complex](https://platform.claude.com/docs/en/build-with-claude/structured-outputs/troubleshooting#tips-for-reducing-schema-complexity).

## Grammar compilation and caching

The API compiles each schema into a grammar and caches it:

* **First request latency:** The first time you use a specific schema, there is additional latency while the grammar compiles.
* **Automatic caching:** Compiled grammars are cached for 24 hours from last use, making subsequent requests much faster.
* **Cache invalidation:** Changing the JSON schema structure invalidates the grammar cache. When a request uses both structured outputs and tool use, changing its set of tools does too. Changing only `description` fields doesn’t.
* **Grammar state:** Grammar state resets between sections, so [thinking](https://platform.claude.com/docs/en/build-with-claude/thinking) stays free of the schema.

## Aliases and fallbacks

A request with a schema moves from one of these models to a later one only if you name the later model in `model` or in a `fallbacks` entry (see [Server-side fallback](https://platform.claude.com/docs/en/build-with-claude/refusals-and-fallback/server-side-fallback)). A model alias or `fallbacks: "default"` doesn’t move it.

## Sections for later models only

These pages and sections describe only models later than Claude 5.5:

* [Streaming structured outputs](https://platform.claude.com/docs/en/build-with-claude/structured-outputs#streaming-structured-outputs), and the note on citations with web search in [Structured outputs](https://platform.claude.com/docs/en/build-with-claude/structured-outputs#feature-compatibility)
* [A strict tool call is missing or cut off](https://platform.claude.com/docs/en/build-with-claude/structured-outputs/troubleshooting#a-strict-tool-call-is-missing-or-cut-off) in Troubleshooting structured outputs, except the advice to run tools only at `tool_use`
* The notes in [The JSON is cut off](https://platform.claude.com/docs/en/build-with-claude/structured-outputs/troubleshooting#the-json-is-cut-off) on leaving room for twice the output, on output that the response doesn’t return, and on stopping before the limit
* [When a call doesn’t match](https://platform.claude.com/docs/en/agents-and-tools/tool-use/strict-tool-use#when-a-call-does-not-match) and [Streaming strict tool calls](https://platform.claude.com/docs/en/agents-and-tools/tool-use/strict-tool-use#streaming-strict-tool-calls) in Strict tool use. The warning there about when to run tool calls applies to all models.
* The notes on strict tool inputs in [Streaming messages](https://platform.claude.com/docs/en/build-with-claude/streaming#input-json-delta) and [Fine-grained tool streaming](https://platform.claude.com/docs/en/agents-and-tools/tool-use/fine-grained-tool-streaming)
* The order of properties in [Property ordering](https://platform.claude.com/docs/en/build-with-claude/structured-outputs/schema-rules#property-ordering), and [Schema compilation](https://platform.claude.com/docs/en/build-with-claude/structured-outputs/schema-rules#schema-compilation) in Structured outputs schema rules, except the 429 error, which applies to all models

## Next steps

<CardGroup cols={2}>
  <Card title="Structured outputs" icon="book" href="https://platform.claude.com/docs/en/build-with-claude/structured-outputs">
    What structured outputs are, when to use them, and a first request.
  </Card>

  <Card title="Migration guides" icon="list" href="https://platform.claude.com/docs/en/about-claude/models/migration-guide">
    Move to another Claude model.
  </Card>
</CardGroup>