---
title: Structured outputs schema rules
url: https://platform.claude.com/docs/en/build-with-claude/structured-outputs/schema-rules
description: The JSON Schema features that structured outputs support, property order, complexity limits, and schema compilation.
featureMetadata:
  status: stable
  zdr:
    eligibility: qualified
    note: "Restrictions apply to [Covered Models](https://platform.claude.com/docs/en/manage-claude/api-and-data-retention#model-specific-data-retention-requirements). Your prompts and Claude's outputs are not stored. Only the JSON schema is cached, for up to 24 hours since last use. This also covers strict tool use (`strict: true` on tools), which uses the same grammar pipeline."
  supportedModels:
    - claude-fable-5-2
    - claude-mythos-5-2
    - claude-fable-5-1
    - claude-mythos-5-1
    - claude-fable-5
    - claude-mythos-5
    - claude-mythos-preview
    - claude-opus-5-6
    - claude-opus-5-5
    - claude-opus-5
    - claude-sonnet-5-6
    - claude-sonnet-5-5
    - claude-sonnet-5
    - claude-haiku-5-5
    - claude-haiku-4-5-20251001
    - claude-opus-4-8
    - claude-opus-4-7
    - claude-opus-4-6
    - claude-sonnet-4-6
    - claude-opus-4-5-20251101
  supportedPlatforms:
    Claude API: stable
    Amazon Bedrock: stable
    Amazon Bedrock (bedrock-runtime): stable
    Claude Platform on AWS: stable
    Claude Models on Google Cloud (Anthropic managed): stable
    Claude Models on Google Cloud (Google managed): stable
    Microsoft Foundry: stable
---

Some rules and limits differ on Claude 5.5 and earlier models. See [Structured outputs on Claude 5.5 and earlier](https://platform.claude.com/docs/en/build-with-claude/structured-outputs/earlier-models).

## JSON Schema limitations

Structured outputs support standard JSON Schema with some limitations. JSON outputs and [strict tool use](https://platform.claude.com/docs/en/agents-and-tools/tool-use/strict-tool-use) share these limitations.

### Supported features

You can use these features in a schema:

* All basic types: object, array, string, integer, number, boolean, null
* `enum` and `const` (strings, numbers, booleans, or nulls only), which the output matches exactly
* `anyOf` and `allOf`, except the uses listed under [Unsupported features](https://platform.claude.com/docs/en/build-with-claude/structured-outputs/schema-rules#unsupported-features)
* `$ref`, `$defs`, and `definitions`
* `default` property for all supported types
* `required` and `additionalProperties` (must be set to `false` for objects)
* String formats: `date-time`, `time`, `date`, `duration`, `email`, `hostname`, `uri`, `ipv4`, `ipv6`, `uuid`
* `pattern`, with the features listed under [Regex patterns](https://platform.claude.com/docs/en/build-with-claude/structured-outputs/schema-rules#regex-patterns)
* Array `minItems` (only values 0 and 1 supported)

### Unsupported features

These features return a 400 error with details:

* Recursive schemas that use `$defs` or `definitions`
* `oneOf` (use `anyOf` instead)
* `not`
* `anyOf` in the same schema object as keywords such as `type` or `properties` (annotations such as `title` and `description` are fine)
* `allOf` with schemas that conflict (for example, different `type` values)
* `allOf` with two or more schemas when one of them directly contains `$ref`, `anyOf`, or `allOf`
* Complex types within enums
* External `$ref` (for example, `'$ref': 'http://...'`)
* Numerical constraints (such as `minimum`, `maximum`, `multipleOf`)
* Array constraints beyond `minItems` of 0 or 1
* `additionalProperties` set to anything other than `false` (see [Objects with arbitrary keys](https://platform.claude.com/docs/en/build-with-claude/structured-outputs/schema-rules#objects-with-arbitrary-keys))

Most [keywords that aren’t part of JSON Schema](https://platform.claude.com/docs/en/build-with-claude/structured-outputs/schema-rules#schema-keywords) also return a 400 error.

The API accepts `minLength` and `maxLength` but doesn’t enforce them, so check string lengths in your own code.

The API also accepts a reference to the root schema (`"$ref": "#"`) outside `$defs` and `definitions`, but recursive schemas aren’t supported. To return a tree, use a flat array in which each item names its parent.

Most SDK helpers can [transform a schema](https://platform.claude.com/docs/en/build-with-claude/structured-outputs/sdk-helpers#how-sdk-transformation-works) that uses unsupported constraints.

### Nonstandard keywords

Most keywords that aren’t part of JSON Schema return a 400 error that names the keyword:

* **Examples:** OpenAPI’s `nullable` and a custom `x-order`.
* **Sources:** Pydantic’s `json_schema_extra`, Zod’s `.meta()`, ArkType’s `.configure()`, or an MCP server’s schema that you send as a strict tool. The Python and TypeScript helpers for JSON outputs move these keywords into `description`. Strict tools and raw schemas keep them, so remove them there.
* **Instead of `nullable`:** Use a type list with `null`, such as `"type": ["string", "null"]`. If the schema has `enum`, `const`, or `allOf`, make it one branch of an `anyOf` and make `{"type": "null"}` the other.

The following keywords return a 400 error only on an object or next to `anyOf` or `$ref`. Elsewhere, the API accepts them but doesn’t enforce them:

* `example`
* Pydantic’s `ge`, `gt`, `le`, and `lt`
* Pydantic’s `multiple_of`, `max_digits`, and `decimal_places`

### Regex patterns

The `pattern` keyword supports these regex features:

* Full matching (`^...$`) and partial matching
* Quantifiers: `*`, `+`, `?`, simple `{n,m}` cases
* Character classes: `[]`, `.`, `\d`, `\w`, `\s`
* Groups: `(...)`

It doesn’t support these features:

* Backreferences to groups (for example, `\1`, `\2`)
* Lookahead/lookbehind assertions (for example, `(?=...)`, `(?!...)`)
* Word boundaries: `\b`, `\B`
* Complex `{n,m}` quantifiers with large ranges

Simple regex patterns work well. Complex patterns might result in 400 errors.

## Objects with arbitrary keys

List every key of an object, either in `properties` or as a field of the class or schema you pass to the SDK. Because `additionalProperties` must be `false`, Claude can only return the keys you list.

The API accepts an object with empty or missing `properties`, but Claude can only return `{}` for it. A map, dictionary, or record type lists no keys:

* **Python and TypeScript:** The SDK sends a `dict` or `z.record()` field as an object with empty `properties`. If you know the keys, use a nested Pydantic model or `z.object()`.
* **Java and Ruby:** The SDK raises an error.

If you don’t know the keys in advance, use an array instead. Give each item a `key` and a `value`, as in this schema:

```json
{
  "type": "array",
  "items": {
    "type": "object",
    "properties": {
      "key": { "type": "string" },
      "value": { "type": "string" }
    },
    "required": ["key", "value"],
    "additionalProperties": false
  }
}
```

## Property ordering

Read values by key, not by position:

* **Required properties:** In JSON outputs, they keep the order of your schema’s `properties`.
* **Optional properties:** With most schemas, they can appear in any position.
* **Strict tool inputs:** Properties can appear in any order.

To avoid losing values on any model, it’s good practice to make each property required and to allow `null` for a value that your input might lack. On Claude 5.5 and earlier models, properties that allow `null` count toward the [limit on union types](https://platform.claude.com/docs/en/build-with-claude/structured-outputs/earlier-models#complexity-limits). See [A value is made up or missing](https://platform.claude.com/docs/en/build-with-claude/structured-outputs/troubleshooting#a-value-is-made-up-or-missing) and [An array stops after its first item](https://platform.claude.com/docs/en/build-with-claude/structured-outputs/troubleshooting#an-array-stops-after-its-first-item) in Troubleshooting structured outputs.

## Schema complexity limits

The API compiles your JSON schemas. More complex schemas take longer to compile. To protect against excessive compilation times, the API limits how complex your schemas can be.

### Explicit limits

The only explicit limit is 256 tools with `strict: true` in each request.

### Additional internal limits

Additional internal limits apply to the size of the compiled schemas. Features such as optional parameters, union types, nested objects, and the number of tools interact in ways that can make the compiled result disproportionately large. A request can exceed these limits even if it meets the explicit limit.

A request that exceeds the internal limits returns a 400 error with the message `Schema is too complex for compilation.` The error means that the combined complexity of your schemas exceeds what can be efficiently compiled. As a final limit, the API also enforces a **compilation timeout of 180 seconds**. Schemas that pass the explicit check but produce very large compiled results might reach it. To fix either one, [reduce your schema’s complexity](https://platform.claude.com/docs/en/build-with-claude/structured-outputs/troubleshooting#tips-for-reducing-schema-complexity).

## Schema compilation

The API compiles a JSON output schema before Claude runs, which can add latency for a large schema. It happens after any change to the schema, including a `description`, and it can happen again with the same schema.

A request with a JSON output schema can return one of these errors before Claude runs:

* **429 `rate_limit_error`** with the error code `schema_compilation_rate_limit_exceeded`. Your organization used up its share of compile time, for example by sending many different schemas. A schema that was compiled before can then get this error too. Retry later, or send fewer different schemas. On Claude Models on Google Cloud (Google managed) and Amazon Bedrock, this case returns a 529 error.
* **529 `overloaded_error`** while the API is busy compiling schemas. Retry later.

In a batch, the API retries the request until the batch expires.

The following requests are more likely to get these errors, even with one schema. Send them more slowly:

* Requests on Claude Models on Google Cloud (Google managed) or Amazon Bedrock
* Requests from an organization with [HIPAA readiness](https://platform.claude.com/docs/en/manage-claude/api-and-data-retention#hipaa-readiness) enabled
* Requests in a workspace with a [customer-managed encryption key](https://platform.claude.com/docs/en/manage-claude/cmek)

## Next steps

<CardGroup cols={2}>
  <Card title="Troubleshooting structured outputs" icon="wrench" href="https://platform.claude.com/docs/en/build-with-claude/structured-outputs/troubleshooting">
    Fix cut-off JSON, schema errors, and unexpected values.
  </Card>

  <Card title="Structured outputs SDK helpers" icon="terminal" href="https://platform.claude.com/docs/en/build-with-claude/structured-outputs/sdk-helpers">
    How the SDKs transform schemas, and the Java, PHP, and Ruby options.
  </Card>
</CardGroup>