---
title: Structured outputs SDK helpers
url: https://platform.claude.com/docs/en/build-with-claude/structured-outputs/sdk-helpers
description: How the SDKs transform schemas for structured outputs, and the schema options in Java, PHP, and Ruby.
featureMetadata:
  status: stable
  zdr:
    eligibility: qualified
    note: "Restrictions apply to [Covered Models](https://platform.claude.com/docs/en/manage-claude/api-and-data-retention#model-specific-data-retention-requirements). Your prompts and Claude's outputs are not stored. Only the JSON schema is cached, for up to 24 hours since last use. This also covers strict tool use (`strict: true` on tools), which uses the same grammar pipeline."
  supportedModels:
    - claude-fable-5-2
    - claude-mythos-5-2
    - claude-fable-5-1
    - claude-mythos-5-1
    - claude-fable-5
    - claude-mythos-5
    - claude-mythos-preview
    - claude-opus-5-6
    - claude-opus-5-5
    - claude-opus-5
    - claude-sonnet-5-6
    - claude-sonnet-5-5
    - claude-sonnet-5
    - claude-haiku-5-5
    - claude-haiku-4-5-20251001
    - claude-opus-4-8
    - claude-opus-4-7
    - claude-opus-4-6
    - claude-sonnet-4-6
    - claude-opus-4-5-20251101
  supportedPlatforms:
    Claude API: stable
    Amazon Bedrock: stable
    Amazon Bedrock (bedrock-runtime): stable
    Claude Platform on AWS: stable
    Claude Models on Google Cloud (Anthropic managed): stable
    Claude Models on Google Cloud (Google managed): stable
    Microsoft Foundry: stable
---

## How SDK transformation works

Most SDK helpers transform schemas that use unsupported features, in these steps:

1. **Remove unsupported constraints** (for example, `minimum`, `maximum`, `minLength`, `maxLength`).
2. **Update descriptions** by adding each unsupported constraint to the field’s description (for example, `{minimum: 100}`).
3. **Add `additionalProperties: false`** to all objects.
4. **Filter string formats** to the supported list only.
5. **Validate responses** against your original schema and all its constraints, if the helper validates responses.

Claude receives a simplified schema. For example, a field with `minimum: 100` becomes a plain integer in the sent schema, and the SDK adds `{minimum: 100}` to the field’s description. A helper that validates responses still checks the response against `minimum: 100` in your code.

The Java SDK doesn’t transform schemas. Its [local schema validation](https://platform.claude.com/docs/en/build-with-claude/structured-outputs/sdk-helpers#local-schema-validation) rejects unsupported constraints.

## Java

Declare your schema classes as top-level classes or `static` nested classes. The SDK uses the Jackson Databind library (`com.fasterxml.jackson.databind`) to deserialize JSON responses into your class instances, and Jackson can’t instantiate non-static inner classes.

### Generic type erasure

Java retains generic type information for fields in the class’s metadata, but generic type erasure applies in other scopes. Although a JSON schema can be derived from a `BookList.books` field with type `List<Book>`, a valid JSON schema cannot be derived from a local variable of that same type.

### Conversion errors

If an error occurs while converting a JSON response to a Java class instance, the error message includes the JSON response to help with diagnosis. If your JSON response might contain sensitive information, avoid logging it directly, or ensure that you redact any sensitive details from the error message.

### Local schema validation

Structured outputs support a [subset of the JSON Schema language](https://platform.claude.com/docs/en/build-with-claude/structured-outputs/schema-rules#json-schema-limitations). The SDK generates schemas automatically from classes to align with this subset. The `outputConfig(Class<T>)` method performs a validation check on the schema derived from the specified class.

* **Local validation:** The SDK validates the schema without sending a request.
* **Remote validation:** The API also validates the JSON schema when it receives the request.
* **Version compatibility:** If the SDK version is outdated, local validation might reject a schema that remote validation accepts.
* **Disabling local validation:** Pass `JsonSchemaLocalValidation.NO` if you encounter compatibility issues:

```java
import com.anthropic.core.JsonSchemaLocalValidation;
// ...

static class BookList {
    public List<String> books;
}

void main() {
    StructuredMessageCreateParams<BookList> createParams = MessageCreateParams.builder()
        .model(Model.CLAUDE_OPUS_5_6)
        .maxTokens(2048)
        .outputConfig(BookList.class, JsonSchemaLocalValidation.NO)
        .addUserMessage("List some famous late twentieth century novels.")
        .build();
}
```

### Streaming

Structured outputs also work with streaming. As responses arrive in stream events, you need to accumulate the full response before deserializing the JSON.

Use `MessageAccumulator` to collect the JSON strings from the stream. Once accumulated, call `MessageAccumulator.message(Class<T>)` to convert the accumulated `Message` into a `StructuredMessage`, which automatically deserializes the JSON into your Java class.

### JSON schema properties

When the SDK derives a JSON schema from your Java classes, it includes all properties represented by `public` fields or `public` getter methods by default and excludes non-`public` fields and getter methods.

To change what’s included, use [Jackson annotations](https://platform.claude.com/docs/en/build-with-claude/structured-outputs/sdk-helpers#annotations-jackson-and-swagger).

If you define `private` fields with `public` getter methods, the SDK derives the property name from the getter (for example, `private` field `myValue` with `public` method `getMyValue()` produces a `"myValue"` property). To use a non-conventional getter name, annotate the method with `@JsonProperty`.

Each class must define at least one property for the JSON schema. A validation error occurs if no fields or getter methods can produce schema properties, such as when:

* There are no fields or getter methods in the class
* All `public` members are annotated with `@JsonIgnore`
* All non-`public` members lack `@JsonProperty` annotations
* A field uses a `Map` type, which produces an empty `"properties"` field (to avoid this, see [Objects with arbitrary keys](https://platform.claude.com/docs/en/build-with-claude/structured-outputs/schema-rules#objects-with-arbitrary-keys))

### Composition and inheritance

Your Java classes can use composition and inheritance to share structure when defining JSON schemas. Each pattern affects the output structure differently.

**Composition** produces nested JSON output. Deriving a schema from class `Composed` that composes `A` and `B`:

```java
static class A {
    public String a;
}

static class B {
    public String b;
}

static class Composed {
    public A composedA;
    public B composedB;
}
```

The JSON output has this nested structure:

```json Output
{
  "composedA": { "a": "hello" },
  "composedB": { "b": "world" }
}
```

**Inheritance** produces flat JSON output. Deriving a schema from class `Derived` that extends `Base`:

```java
static class Base {
    public String a;
}

static class Derived extends Base {
    public String b;
}
```

The JSON output has this flat structure:

```json Output
{
  "a": "hello",
  "b": "world"
}
```

### Annotations (Jackson and Swagger)

You can use Jackson Databind annotations to enrich the JSON schema derived from your Java classes:

```java
import com.fasterxml.jackson.annotation.JsonClassDescription;
import com.fasterxml.jackson.annotation.JsonIgnore;
import com.fasterxml.jackson.annotation.JsonPropertyDescription;

static class Person {

    @JsonPropertyDescription("The first name and surname of the person")
    public String name;

    public int birthYear;

    @JsonPropertyDescription("The year the person died, or 'present' if the person is living.")
    public String deathYear;
}

@JsonClassDescription("The details of one published book")
static class Book {

    public String title;
    public Person author;

    @JsonPropertyDescription("The year in which the book was first published.")
    public int publicationYear;

    @JsonIgnore
    public String genre;
}

static class BookList {
    public List<Book> books;
}
```

Annotation summary:

* `@JsonClassDescription`: Add a description to a class
* `@JsonPropertyDescription`: Add a description to a field or getter method
* `@JsonIgnore`: Exclude a `public` field or getter from the schema
* `@JsonProperty`: Include a non-`public` field or getter in the schema

If you use `@JsonProperty(required = false)`, the SDK ignores the `false` value. Class-derived schemas always mark all properties as required.

You can also use Swagger Core (OpenAPI 3) `@Schema` and `@ArraySchema` annotations for type-specific constraints:

```java
import io.swagger.v3.oas.annotations.media.ArraySchema;
import io.swagger.v3.oas.annotations.media.Schema;

static class Article {

    @ArraySchema(minItems = 1)
    public List<String> authors;

    public String title;

    @Schema(format = "date")
    public String publicationDate;

    public int pageCount;
}
```

Local validation checks that you haven’t used any unsupported constraint keywords, but constraint values aren’t validated locally. For example, an unsupported `"format"` value might pass local validation but cause a remote error.

If you use both Jackson and Swagger annotations to set the same schema field, the Jackson annotation takes precedence.

## PHP

### Type inference

The SDK maps native PHP 8 property types to JSON Schema:

| PHP type | JSON Schema |
| ----- | ----- |
| `string` | `"string"` |
| `int` | `"integer"` |
| `float` | `"number"` |
| `bool` | `"boolean"` |
| `array` | `"array"` (see the paragraph after this table) |
| `?type` (nullable) | Optional field |
| Class implementing `StructuredOutputModel` | Nested object |

For `array` properties, the SDK adds an `items` schema only when the element type is a nested `StructuredOutputModel`, declared with `#[Constrained(itemClass: MyModel::class)]` or a `/** @var MyModel[] */` docblock. Arrays of scalars (`string[]`, `int[]`) emit an unconstrained `{"type":"array"}`.

All non-nullable properties become required fields.

### Constraints

Add constraints with the `#[Constrained]` attribute:

```php
use Anthropic\Lib\Attributes\Constrained;
use Anthropic\Lib\Concerns\StructuredOutputModelTrait;
use Anthropic\Lib\Contracts\StructuredOutputModel;

class Address implements StructuredOutputModel { use StructuredOutputModelTrait; public string $street; }

class Profile implements StructuredOutputModel
{
    use StructuredOutputModelTrait;

    #[Constrained(description: 'Age in years', minimum: 0, maximum: 150)]
    public int $age;

    #[Constrained(format: 'email')]
    public string $email;

    #[Constrained(itemClass: Address::class, minItems: 1)]
    public array $addresses;
}
```

**API-enforced constraints** (sent in the schema): `description`, `format`, `const`, `itemClass`, `minItems` (0 or 1 only).

**SDK-validated constraints** (removed from the sent schema, appended to the description, and validated against the response): `minimum`, `maximum`, `multipleOf`, `minLength`, `maxLength`.

## Ruby

The Ruby SDK supports additional model definition features for richer schemas:

* **`doc:` keyword:** Add descriptions to fields for more informative schema output
* **`Anthropic::ArrayOf[T]`:** Typed arrays. Pass array-level constraints (`min_items:`, `max_items:`) as keywords on `required`/`optional`, not on `ArrayOf` itself
* **`Anthropic::EnumOf[:a, :b]`:** Enum fields with constrained values
* **`Anthropic::UnionOf[T1, T2]`:** Union types mapped to `anyOf`

```ruby
class FamousNumber < Anthropic::BaseModel
  required :value, Float
  optional :reason, String, doc: "why is this number mathematically significant?"
end

class Output < Anthropic::BaseModel
  required :numbers, Anthropic::ArrayOf[FamousNumber], min_items: 3, max_items: 5
end

message = client.messages.create(
  model: Anthropic::Model::CLAUDE_OPUS_5_6,
  max_tokens: 1024,
  messages: [{ role: "user", content: "give me some famous numbers" }],
  output_config: { format: Output }
)

message.parsed_output
# => #<Output numbers=[#<FamousNumber value=3.14159... reason="Pi is...">...]>
```

## Next steps

<CardGroup cols={2}>
  <Card title="Structured outputs schema rules" icon="check" href="https://platform.claude.com/docs/en/build-with-claude/structured-outputs/schema-rules">
    Supported JSON Schema features, property order, complexity limits, and schema compilation.
  </Card>

  <Card title="Using a raw JSON schema for structured outputs" icon="code-brackets" href="https://platform.claude.com/docs/en/build-with-claude/structured-outputs/raw-json-schema">
    Send a schema from a file, an OpenAPI spec, or code.
  </Card>
</CardGroup>